# Individual Contributor License Agreement ("Agreement") v2.2

Thank you for your interest in the claude-tag-plugins project (the "Project"), owned and managed by Anthropic, PBC (the "Company"). To clarify the intellectual property license granted with Contributions from any person or entity, the Company must have on file a signed Contributor License Agreement ("CLA") from each Contributor, indicating agreement with the license terms below. This agreement is for your protection as a Contributor as well as the protection of the Company and its users. It does not change your rights to use your own Contributions for any other purpose.

You accept and agree to the following terms and conditions for Your Contributions (present and future) that you submit to the Company. In return, the Company shall not use Your Contributions in a way that is contrary to the public benefit or inconsistent with its bylaws in effect at the time of the Contribution. Except for the license granted herein to the Company and recipients of software distributed by the Company, You reserve all right, title, and interest in and to Your Contributions.

## 1. Definitions

"You" (or "Your") shall mean the copyright owner or legal entity authorized by the copyright owner that is making this Agreement with the Company. For legal entities, the entity making a Contribution and all other entities that control, are controlled by, or are under common control with that entity are considered to be a single Contributor. For the purposes of this definition, "control" means (i) the power, direct or indirect, to cause the direction or management of such entity, whether by contract or otherwise, or (ii) ownership of fifty percent (50%) or more of the outstanding shares, or (iii) beneficial ownership of such entity.

"Contribution" shall mean any original work of authorship, including any modifications or additions to an existing work, that is intentionally submitted by You to the Company for inclusion in, or documentation of, any of the products owned or managed by the Company (the "Work"). For the purposes of this definition, "submitted" means any form of electronic, verbal, or written communication sent to the Company or its representatives, including but not limited to communication on electronic mailing lists, source code control systems, and issue tracking systems that are managed by, or on behalf of, the Company for the purpose of discussing and improving the Work, but excluding communication that is conspicuously marked or otherwise designated in writing by You as "Not a Contribution."

## 2. Grant of Copyright License

Subject to the terms and conditions of this Agreement, You hereby grant to the Company and to recipients of software distributed by the Company a perpetual, worldwide, non-exclusive, no-charge, royalty-free, irrevocable copyright license to reproduce, prepare derivative works of, publicly display, publicly perform, sublicense, and distribute Your Contributions and such derivative works.

## 3. Grant of Patent License

Subject to the terms and conditions of this Agreement, You hereby grant to the Company and to recipients of software distributed by the Company a perpetual, worldwide, non-exclusive, no-charge, royalty-free, irrevocable (except as stated in this section) patent license to make, have made, use, offer to sell, sell, import, and otherwise transfer the Work, where such license applies only to those patent claims licensable by You that are necessarily infringed by Your Contribution(s) alone or by combination of Your Contribution(s) with the Work to which such Contribution(s) was submitted. If any entity institutes patent litigation against You or any other entity (including a cross-claim or counterclaim in a lawsuit) alleging that your Contribution, or the Work to which you have contributed, constitutes direct or contributory patent infringement, then any patent licenses granted to that entity under this Agreement for that Contribution or Work shall terminate as of the date such litigation is filed.

## 4. Legal Entitlement

You represent that you are legally entitled to grant the above license. If your employer(s) has rights to intellectual property that you create that includes your Contributions, you represent that you have received permission to make Contributions on behalf of that employer, that your employer has waived such rights for your Contributions to the Company, or that your employer has executed a separate Corporate CLA with the Company.

## 5. Original Creation

You represent that each of Your Contributions is Your original creation (see section 7 for submissions on behalf of others). You represent that Your Contribution submissions include complete details of any third-party license or other restriction (including, but not limited to, related patents and trademarks) of which you are personally aware and which are associated with any part of Your Contributions.

## 6. Support and Warranties

You are not expected to provide support for Your Contributions, except to the extent You desire to provide support. You may provide support for free, for a fee, or not at all. Unless required by applicable law or agreed to in writing, You provide Your Contributions on an "AS IS" BASIS, WITHOUT WARRANTIES OR CONDITIONS OF ANY KIND, either express or implied, including, without limitation, any warranties or conditions of TITLE, NON-INFRINGEMENT, MERCHANTABILITY, or FITNESS FOR A PARTICULAR PURPOSE.

## 7. Third-Party Work

Should You wish to submit work that is not Your original creation, You may submit it to the Company separately from any Contribution, identifying the complete details of its source and of any license or other restriction (including, but not limited to, related patents, trademarks, and license agreements) of which you are personally aware, and conspicuously marking the work as "Submitted on behalf of a third-party: [named here]".

## 8. Notification

You agree to notify the Company of any facts or circumstances of which you become aware that would make these representations inaccurate in any respect.
