# Contributor Covenant Code of Conduct

## Our Pledge

We as members, contributors, and leaders pledge to make participation in our
community a harassment-free experience for everyone, regardless of age, body
size, visible or invisible disability, ethnicity, sex characteristics, gender
identity and expression, level of experience, education, socio-economic status,
nationality, personal appearance, race, religion, or sexual identity
and orientation.

We pledge to act and interact in ways that contribute to an open, welcoming,
diverse, inclusive, and healthy community.

## Our Standards

Examples of behavior that contributes to a positive environment for our
community include:

- Demonstrating empathy and kindness toward other people
- Being respectful of differing opinions, viewpoints, and experiences
- Giving and gracefully accepting constructive feedback
- Accepting responsibility and apologizing to those affected by our mistakes,
  and learning from the experience
- Focusing on what is best not just for us as individuals, but for the
  overall community

Examples of unacceptable behavior include:

- The use of sexualized language or imagery, and sexual attention or
  advances of any kind
- Trolling, insulting or derogatory comments, and personal or political attacks
- Public or private harassment
- Publishing others' private information, such as a physical or email
  address, without their explicit permission
- Other conduct which could reasonably be considered inappropriate in a
  professional setting

## Enforcement Responsibilities

Community leaders are responsible for clarifying and enforcing our standards of
acceptable behavior and will take appropriate and fair corrective action in
response to any behavior that they deem inappropriate, threatening, offensive,
or harmful.

Community leaders have the right and responsibility to remove, edit, or reject
comments, commits, code, wiki edits, issues, and other contributions that are
not aligned to this Code of Conduct, and will communicate reasons for moderation
decisions when appropriate.

## Scope

This Code of Conduct applies within all community spaces, and also applies when
an individual is officially representing the community in public spaces.
Examples of representing our community include using an official e-mail address,
posting via an official social media account, or acting as an appointed
representative at an online or offline event.

## Enforcement

Instances of abusive, harassing, or otherwise unacceptable behavior may be
reported to the community leaders responsible for enforcement at
**opensource@anthropic.com**. All complaints will be reviewed and investigated
promptly and fairly.

All community leaders are obligated to respect the privacy and security of the
reporter of any incident.

## Enforcement Guidelines

Community leaders will follow these Community Impact Guidelines in determining
the consequences for any action they deem in violation of this Code of Conduct:

### 1. Correction

**Community Impact**: Use of inappropriate language or other behavior deemed
unprofessional or unwelcome in the community.

**Consequence**: A private, written warning from community leaders, providing
clarity around the nature of the violation and an explanation of why the
behavior was inappropriate. A public apology may be requested.

### 2. Warning

**Community Impact**: A violation through a single incident or series
of actions.

**Consequence**: A warning with consequences for continued behavior. No
interaction with the people involved, including unsolicited interaction with
those enforcing the Code of Conduct, for a specified period of time. This
includes avoiding interactions in community spaces as well as external channels
like social media. Violating these terms may lead to a temporary or
permanent ban.

### 3. Temporary Ban

**Community Impact**: A serious violation of community standards, including
sustained inappropriate behavior.

**Consequence**: A temporary ban from any sort of interaction or public
communication with the community for a specified period of time. No public or
private interaction with the people involved, including unsolicited interaction
with those enforcing the Code of Conduct, is allowed during this period.
Violating these terms may lead to a permanent ban.

### 4. Permanent Ban

**Community Impact**: Demonstrating a pattern of violation of community
standards, including sustained inappropriate behavior, harassment of an
individual, or aggression toward or disparagement of classes of individuals.

**Consequence**: A permanent ban from any sort of public interaction within
the community.

## Attribution

This Code of Conduct is adapted from the [Contributor Covenant][homepage],
version 2.0, available at
https://www.contributor-covenant.org/version/2/0/code_of_conduct.html.

Community Impact Guidelines were inspired by
[Mozilla's code of conduct enforcement ladder](https://github.com/mozilla/diversity).

[homepage]: https://www.contributor-covenant.org

For answers to common questions about this code of conduct, see the FAQ at
https://www.contributor-covenant.org/faq.
