# Security Policy

Thank you for helping us keep claude-tag-plugins and the systems they interact with secure.

## Reporting Security Issues

This repository is maintained by [Anthropic](https://www.anthropic.com/).

The security of our systems and user data is Anthropic's top priority. We appreciate the work
of security researchers acting in good faith in identifying and reporting potential
vulnerabilities.

Our security program is managed on HackerOne and we ask that any validated vulnerability in
this functionality be reported through their
[submission form](https://hackerone.com/4f1f16ba-10d3-4d09-9ecc-c721aad90f24/embedded_submissions/new).

## Anthropic Bug Bounty

Our Bug Bounty Program Guidelines are defined on our
[HackerOne program page](https://hackerone.com/anthropic).
